# Changelog

## [0.1.2](https://github.com/anthropics/anthropic-cli/compare/sandboxes-v0.1.1...sandboxes-v0.1.2) (2026-12-09)

### Bug Fixes

* **sandboxes:** update the sandbox image's ant from 2.5.0 to 2.16.0


### Chores

* bump go sdk to v2.20.0

## [0.1.1](https://github.com/anthropics/anthropic-cli/compare/sandboxes-v0.1.0...sandboxes-v0.1.1) (2026-11-24)

### Bug Fixes

* **sandboxes:** make the worker's start check hold up under packet loss

  The check now has to pass twice in a row and waits longer for each address, so a worker starts a few seconds later.

* **sandboxes:** use the v1beta1 Agent Sandbox API on GKE clusters that serve it

  GKE 1.37.2-gke.1325000 removes the API version that 0.1.0 uses. Upgrade before the cluster reaches it, and follow "Upgrading a GKE cluster" in `sandboxes/kubernetes/README.md`, which also covers Google's warning about upgrades to 1.36.3-gke.1767000 or later. On `gke` the 0.1.0 dispatcher image does not start under this chart, so move pinned digests or `image.tag` in the same upgrade. The chart has a new setting, `gke.sandboxAPIVersion`, and refuses an upgrade by Helm 4.0.0 to 4.1.0 where both versions are served. The dispatcher has a new flag, `-claim-mode`, and `-api-version` takes `auto`.


### Chores

* bump go sdk to v2.15.0
* **sandboxes:** add a script that installs the Agent Sandbox controller on clusters other than GKE

  `sandboxes/kubernetes/install-agent-sandbox.sh` installs upstream release v1.0.1, checks its manifest against a recorded SHA-256 and pins the controller's image by digest. It changes nothing on a cluster that has another controller, unless you pass `--replace`.

## [0.1.0](https://github.com/anthropics/anthropic-cli/compare/sandboxes-v0.0.1...sandboxes-v0.1.0) (2026-11-06)

### Features

* **sandboxes:** add the Helm chart, dispatcher and sandbox image for running Claude Managed Agents self-hosted sandboxes on Kubernetes
* **sandboxes:** publish the dispatcher, sandbox and sandbox source images and the Helm chart to Google Artifact Registry


### Chores

* bump go sdk to v2.7.0
