# Self-hosted sandboxes for Claude Managed Agents

This directory holds the pieces for running the self-hosted sandboxes of
Claude Managed Agents (CMA) for many sessions at once, one isolated sandbox
per session: a dispatcher, the image a sandbox runs, and a recipe that deploys
both on a Kubernetes cluster as one gVisor pod per session, managed by the
[Agent Sandbox](https://github.com/kubernetes-sigs/agent-sandbox) controller.
They work against `https://api.anthropic.com` and against a custom API base
URL alike; the only difference is the base URL in one Secret.

Nothing here changes the `ant` CLI. The directory is its own Go module
(`sandboxes/go.mod`), so its dependencies stay out of the CLI's
module, and the dispatcher is a separate binary.

A single `cma-dispatcher` pod holds the environment key. It polls the
environment's work queue, gives each session its own sandbox pod, and
hands that pod its work secret, which embeds a short-lived session token,
over TLS. The sandbox pod never sees the environment key. Its `fetch`
container proves who the pod is and receives the work secret: on the
upstream controller it presents a Kubernetes service-account token scoped
to the dispatcher, taken from a warm pool; on the GKE add-on, whose
admission policy bans every kubelet-issued credential in a sandbox pod, the
dispatcher creates the sandbox itself, with a nonce (a random value made for
that sandbox alone) in a Secret only that container reads. The dispatcher
accepts that nonce as often as it is presented while the sandbox exists, and
only from the address of the sandbox's running pod. It keeps nonces in memory
only, so after a restart it accepts no earlier nonce, and it gives each
existing sandbox a new one, or replaces the sandbox, before handing it work.

The pod's `worker` container runs `ant beta:worker run` for that one session
on a `/workspace` volume as another user, and holds neither the token nor the
nonce. A NetworkPolicy selects whole pods, so a command the agent runs in the
`worker` container can connect to the dispatcher's port, as the `fetch`
container does. The dispatcher gives a work secret only to a request that
carries the token or the nonce. When the worker exits, the dispatcher deletes
the sandbox if the session is over and suspends it otherwise.

The chart supports GKE, EKS and other clusters with gVisor
([Known gaps](kubernetes/README.md#known-gaps)).

## Layout

- `dispatcher/` — the Go dispatcher binary and its own README, including
  the HTTP contract the sandbox's `fetch` container speaks.
- `image/` — the sandbox image: `Dockerfile`, `ca-filter.sh`, `fetch.sh` and
  `worker.sh`.
- `kubernetes/` — the Helm chart that deploys both on a cluster, and the
  [install guide](kubernetes/README.md).

## Images

Each `sandboxes-vX.Y.Z` release publishes two multi-platform images
(`linux/amd64`, `linux/arm64`), tagged with the release's version:

- `us-docker.pkg.dev/anthropic-public-registry/sandboxes/cma-dispatcher`: the dispatcher
  binary on a distroless base with a CA bundle and nothing else.
- `us-docker.pkg.dev/anthropic-public-registry/sandboxes/cma-sandbox`: Alpine with `bash`,
  `curl`, `jq`, the two scripts, and the `ant` binary that `image/Dockerfile`
  pins and the release notes name.

Beside the sandbox image, and under the same tag, each release publishes
`us-docker.pkg.dev/anthropic-public-registry/sandboxes/cma-sandbox-source`: the source of
that image's GPL and LGPL packages, as Alpine's build recipes and patches and
the upstream archives they name. It holds files only; copy them out to read
them:

```sh
docker create --name cma-sandbox-source us-docker.pkg.dev/anthropic-public-registry/sandboxes/cma-sandbox-source:<version> -
docker cp cma-sandbox-source:/src . && docker rm cma-sandbox-source
```

Each release also publishes the Helm chart, under the same version, as
`oci://us-docker.pkg.dev/anthropic-public-registry/sandboxes/charts/cma-sandboxes`.

In the dispatcher image, `/usr/share/doc/cma-dispatcher` holds this
directory's license and, under `third_party/`, the license of every Go module
compiled into the binary. In the sandbox image,
`/usr/share/doc/cma-sandbox/THIRD_PARTY_NOTICES` lists every Alpine package
with its license and says where the source of the GPL and LGPL ones is,
`licenses/` beside it holds the text of each license named, and `ant/` holds
the license of `ant` and those of Go and every module compiled into it.

The release notes list the digests, and so does the release's
`sandboxes_X.Y.Z_checksums.txt`. Put the two image digests in the chart's
`image.dispatcherDigest` and `image.sandboxDigest`, so the cluster pulls exactly
the images that the release names: a registry tag can be moved, and a digest
cannot. A cluster that admits images by policy can allow exactly those two
digests.

## License

Everything under `sandboxes/` is licensed under the Apache License 2.0; see
[LICENSE](LICENSE).
